Loading
In this lessonBy the end, you’ll be able to
  • Decide when a DM is the right place for a piece of work
  • Name what Claude can and cannot access in a DM
  • Set up a routine that posts to you alone

If you want Claude to act under your own account, in your own tools, on work only you will see, start with Claude in a DM. Here Claude works as an extension of you in your own tools; in a channel it works under its own name (lesson 3). A DM is also the easiest place to try things before anyone else sees them.

What you can do in a DM

Use DMs with Claude for personal work on your own data that isn't posted to any channel. In a DM, you can:

  • Have Claude work as you: in a DM Claude runs on your own Claude account with your connectors, so it can read your calendar, email, and files.
  • Try things before anyone sees them: shape a draft before anyone sees it, or ask something you would rather not post in a channel.
  • Catch up on a public channel: name the channel and Claude searches it for you, without you posting there.
  • Set up routines for yourself: scheduled work, such as a morning brief, that posts to you alone.

Get familiar with what Claude can do for you

A DM is also the easiest place to find out what Claude knows and can do for your work. Start by asking it directly:

What do you know about me, and what sorts of things can you do for my work?

What can you access from here?

What Claude can use in your DMs

In a DM, Claude can draw on:

  • Your daily tools: your calendar, email, and files, through your own connectors.
  • Information across your workspace: any public channel in the workspace, by search, when you name it.
  • Anything you bring to the conversation: file attachments, images, or what you paste into the thread.

Put together, that makes a DM good for work like this:

Loading

Protecting your privacy and data

Trusting Claude to act on your behalf

In a DM, Claude can take action on your behalf. A few things to know before you let it:

  • What Claude learns here stays separate: what Claude learns here is kept to this DM, never added to the notes Claude shares across the workspace.
  • Claude uses your connectors only for what you ask: you can disconnect any of them from your Claude account's connector settings.
  • Anything Claude does in your tools is done under your name: review before you let it send or change something.
  • Your DM is not visible to any channel: nothing you do here reaches the team's channels, and a channel's connections stay with that channel.

When to use a channel instead

A DM keeps the work with you. That is the point of it, and also its limit:

  • Nobody else can see or continue it: a colleague cannot add what they know, correct Claude's answer, or pick the task up while you are away. If you paste the result into a channel later, any correction happens where Claude does not learn from it.
  • Claude works from your own tools: your connectors and what you paste. The systems connected to a team channel, like the CRM or the tracker, are not available here, so questions about them get thinner answers.
  • What it learns stays with you: a preference or correction saved in a DM shapes only your DM; said in a public channel, it helps everyone in that channel.

When any of these matter, ask in a channel. Lesson 5 helps you decide.

Try it

Think of an assistant who has read everything before you sit down, knows what is waiting on you, and has already started the small things. That is the routine you set up here, from the channels you follow.

Set up a morning brief with Claude

In a DM with Claude · 10 minutes, then a minute each morning

  1. Open a DM with Claude and say hello: if it asks you to connect your Claude account, follow the prompt.

  2. Tell it which channels matter to you: name the channels where your work happens and the people whose messages matter most. Or ask Claude to work it out and copy this in:

    @Claude search the workspace and tell me what you find about me, my work and my priorities, then propose the channels you should watch for me.

    Claude comes back with a proposed list of channels to follow.

  3. Ask for the brief: one message with when, what to watch, and what to bring back. Change the underlined parts, then copy it into your DM:

    Loading
  4. Sharpen it when the first one arrives: reply in its thread with what would make it more useful: the format ("more scannable, always include links"), something to track over time ("each week, count how many questions in #sales-requests went unanswered for a day"), or what to prioritize ("messages from [names] first; skip routine posts in [channel]"). Then ask Claude to update the routine with it.

Done when: a brief has arrived in your DM and you have tailored it once so the next one fits how you like to work.

Claude's memory from your DM is available only to you. If you hit an error, the troubleshooting docs can help.

Before you move on

Key takeaway: a DM is you and Claude, working under your name, with your own tools; good for questions, tasks, or responsibilities that belong only to you.

After practicing: A morning brief will be arriving in your DM, and you will have tailored it once so the next one fits how you like to work.