Loading

Claude in a public channel

Lesson 315 min
In this lessonBy the end, you’ll be able to
  • Describe how colleagues build on work in a public channel
  • Explain how what Claude learns in a public channel is shared with everyone in it
  • Have Claude use one connected tool and check the result

If you want Claude to use your team's tools, on work others can see, correct, and continue, ask Claude in a public channel. What Claude learns there helps everyone in the channel, so when more than one place would do, choose this one.

What you can do in a public channel

In a public channel, Claude has access to your team's tools and can be shaped by anyone there, through that channel's instructions and corrections.

A few key things change from a DM:

Loading

In the illustration below, pick a team to watch one piece of work run in its channel: the request, the tools Claude reaches, the artifacts it posts back, and the team steering it.

Loading

What Claude can use in a public channel

On top of what it can do anywhere (lesson 1), Claude can see this channel's full history, including messages from before Claude was added, and use any tools connected to this channel. Whoever sets Claude Tag up decides which tools each channel is connected to, and those tools work the same for everyone who asks there. By default you do not need a Claude account to tag Claude in a channel; the work is covered by the organization.

What connections add

A channel can be connected to tools your team already uses, like GitHub, Google Drive, your CRM, or the team calendar; whoever manages Claude Tag for the channel sets these up. These are called connections. With them, Claude can move straight from the discussion to the work. With the right tools connected in a channel, Claude can:

  • Sales: pull the account from the CRM before a call
  • Data: run the warehouse query that answers the question in the thread
  • Support: draft the reply on a support ticket
  • Engineering: open the pull request for the fix the team just agreed on

In these tools Claude acts as itself, under its own account, with the access the channel was given. Connections open up a different set of use cases for each channel type and job function; the use-case library has examples for each.

Your own connectors, for your requests

Claude can also use the personal connectors you have set up in your own Claude account, like your calendar, inbox, or issue tracker, when a request you make in the channel needs them, where it's available to your organization. Ask @Claude add Thursday's launch review to my calendar in the team channel, and it can do that for you.

In those tools Claude works under your name, the same as in a DM. Claude shows you a prompt that only you can see before it uses your personal connectors in a channel:

  • Allow: Claude posts its responses directly. It first checks each response and holds any that look sensitive for you to review. The check can miss things.
  • Allow with review: Claude shows you every response to approve before it posts.
  • Don't allow: Claude does not use your connectors for this request.

On the Enterprise plan, an Owner of your Claude organization can remove one of the two Allow choices. What Claude posts back is visible to everyone in the channel, like any other reply.

Loading

Protecting your privacy and data

Whose access Claude is using

In a channel, Claude works with one of two kinds of access. In the team's connections it has its own account and acts as itself, so the team can see who did what. In your connectors it acts under your name, and only for you.

  • In a team connection, Claude can do only what Claude's own account in that tool allows: your admin sets up that account, and anything Claude does there appears under Claude's account, not your name.
  • Anyone in the channel can use a team connection with the level of access Claude's account is set to: for example, if that account can make changes in your issue tracker, anyone here can ask Claude to update a ticket; if it can only read, Claude can look tickets up but not change them. How channel access works has more.
  • Your personal connectors serve only your requests: Claude acts under your name in those tools, including making changes, and no one else in the thread can direct that work.
  • You can stop a task that is using your connectors: select Stop under Claude's message saying it is going to use your connectors.
  • No reach into anyone else's private channels or DMs: Claude cannot read them from here.

Everyone in the channel sees the work, so restricted information belongs in a private channel (lesson 4) and work only you should see in a DM (lesson 2).

Try it

Have Claude fetch one real record

In your workspace, in the channel where your work happens · 10 minutes

  1. Ask @Claude what can you access from this channel?

  2. Pick one tool or data source from its list. If a tool you need is missing, ask whoever manages Claude Tag for the channel to connect it.

  3. Have Claude fetch one real item from it. Change the underlined parts to match your channel, then copy it in:

    Loading
  4. Open that item at its source and compare: is Claude's version current, is anything missing that you can see there, and did it say where each figure came from? If something is off, say so in the thread and watch it correct itself.

  5. If a colleague is around, you can also ask them to reply in the thread with one correction and watch Claude take it; that is the part a DM cannot do.

Done when: you've compared what Claude retrieved against the source, and told it about anything that didn't match.

Before you move on

Key takeaway: in a channel the work is the team's: others steer it, the team's tools are in reach, and what Claude learns helps everyone in the channel.

After practicing: You will have had Claude fetch one real record from a connected tool and checked it against the source, and you will know what this channel can access.