Claude Academy
Explore
All resources
Search
Loading
Explore
All resources
Courses
Quiz 1 of 1 · Introduction to Claude Tag
Course quiz
Academy
/
Courses
/
Introduction to Claude Tag
Introduction to Claude Tag
Course quiz
Quiz
15 min
Loading
Previous lesson
Review your team's habits
Up next
Completion badge
Quiz 1 of 1 · Introduction to Claude Tag
Course quiz
Get started with Claude Tag
Tag Claude to see what you can do
Claude in a DM
Claude in a public channel
Claude in a private channel
Pick the right place for the work
Shape how Claude works in your channels
Refine Claude's work through memory and instructions
Proactivity: let Claude reply without being tagged
Put recurring work on a schedule
Run one task well
Write a request Claude can work with
Expand Claude's ownership to larger tasks and ongoing work
Expand what Claude owns
Review your team's habits
Check your understanding
Course quiz
Quiz
Completion badge