What these features add up to
Throughout this course, you have been deepening how Claude understands your work.
- Connections(opens in new tab) showed Claude what tools your team uses and what information is at hand (lesson 3(opens in new tab)).
- Corrections, through memory(opens in new tab) and channel instructions(opens in new tab), taught Claude how your team thinks (lesson 6(opens in new tab)).
- Untagged replies(opens in new tab) taught Claude when to act on its own initiative (lesson 7(opens in new tab)).
- Routines(opens in new tab) taught Claude when to start work without being asked (lesson 8(opens in new tab)).
Together, these give Claude your team's context, let your colleagues shape its work, and keep it working toward a goal for weeks, not only for one request.
These features are visible and can be managed from the channel's Configure page, which opens from the Configure link under any Claude reply. Each channel has its own. Any full member of the channel who is signed in to your organization's Claude account can open it; what you can change there depends on how your organization has set it up. Click through it here:
From tasks to an ongoing job
Claude can run independently across multiple channels, doing work that used to require repeated prompts from you. With Claude in several channels and several tasks running at once, you are able to delegate and steer work at the level of a team rather than one task at a time.
Over time, as you verify more of Claude's work and start to trust what it produces, you can scope it to larger pieces or projects that involve more continuous work and decision-making.
Your role shifts from task-by-task direction to setting goals and directing larger projects. You set the standard once, Claude handles the routine cases, and you review only the decisions that matter. Your attention is the limit now, so ask Claude to group its questions and to bring each decision with what it recommends. This is what teams at Anthropic do: delegate work in bounded ways, keep human judgment for the calls that need it, and improve the system as Claude learns what works (Building effective human-agent teams(opens in new tab)).
Try it
Hand over one ongoing job
In a channel for this work · ongoing; first check after a few days
Pick something you keep healthy over time, like a launch, a stream of decisions, or a resource people depend on. For a launch, that means Claude watches the tracker and the channels, works out why something is stuck, finds what is missing, and brings you the decisions only you can make.
-
Give the work a channel: create or pick one where this work will live; you and Claude both post there.
-
Connect what Claude needs to read: the tracker, the channels where the work happens, the docs where decisions land (lesson 3(opens in new tab)). Ask
what can you access from here?to confirm. -
Tell Claude the goal, what it owns, and which decisions to check with you on: the goal is the channel's north star(opens in new tab), one measurable outcome that a person sets. With a goal to work toward, Claude can propose work, not only respond when something is stuck. Include something like this in your message to Claude:
"The goal: we launch on October 14 with no open blockers. You own keeping us unblocked until then. Read the tracker and these channels. When something is stuck, find out whether we need information or a decision. Get the information yourself. Bring me anything about scope, timeline, or a real trade-off, grouped twice a week."
-
Correct Claude as it goes: when it surfaces something useful or misses something, say so in the thread and save the pattern (lesson 6(opens in new tab)).
Done when: the ownership message is posted in the channel, Claude has acted on it once without being asked, and it has brought you one decision instead of making it.
Before you move on
Key takeaway: extend trust a step at a time, per kind of task: from tasks you check to an ongoing job Claude runs, with clear lines on which decisions come back to you.
After practicing: You will have written down one ongoing responsibility for Claude in a channel it reads, including what it decides and what it brings to you.