Loading

Pick the right place for the work

Lesson 510 min
In this lessonBy the end, you’ll be able to
  • Decide where a piece of work goes
  • Explain why public channels are the default place to work with Claude
  • Place four requests where they belong

Deciding where to ask

Because Claude sits in your workspace like any teammate, you can decide where to ask it the same way you would decide where to ask a person. If you would DM a teammate about it, DM Claude. If it is for a specific group, ask in that group's private channel. If anyone on the team could use it, ask in the public channel where that work happens.

Where you ask also decides who else it helps. In a public channel, colleagues can read the answer instead of asking again, and corrections Claude saves there improve its later replies for everyone in the channel. In a DM, both stay with you. So when more than one place would do, choose the public channel.

When more than one place fits, use the public channel

A public channel gives you a few things a DM cannot:

  • Other people can build on the work: a colleague who sees the thread can add context you did not have, correct a detail, or carry the task on while you are away. Claude reads every one of those replies.
  • What Claude learns helps the whole channel: a correction Claude saves in a public channel goes to the channel's notes, which Claude draws on for everyone there.
  • Setup is done once and serves everyone: the tools connected to a channel, its instructions and its routines work for everyone in it. Each addition makes the next request shorter and the result better.

A DM and a private channel are right for work that is only yours or only a group's. Used for everything else, they keep work private that did not need to be.

Decide where one piece of work goes

Start from who the work is for. Hover over a destination to see the path to it.

Loading

To recap

  • In any of the spaces (channels or DMs), Claude can do the basics from lesson 1.
  • What differs by place is who else is in the work, which tools Claude can use, and where it keeps what it learns.
  • Lesson 6 covers that last part: memory, channel instructions, and how to shape both.
  • To check what applies where you are, ask Claude: what can you access from here?

Try it

Loading

Before you move on

Key takeaway: ask Claude where you would ask a teammate; when more than one place fits, choose the public channel.

After practicing: You will have placed four requests where they belong and seen what happens next in each place.