Loading

Put recurring work on a schedule

Lesson 810 min
In this lessonBy the end, you’ll be able to
  • Set up a routine in one message with day, time, and format
  • Shape a routine by replying to its first post
  • List, change, pause, or stop the routines in a channel

Some work should happen continuously, on a schedule you choose, without you having to ask each time. This may look like a weekly report built from your team's tools, or a daily check that posts only when something needs attention.

Claude can run recurring work as routines: tell it once what the work is and when to run it, and instead of waiting for a mention it runs on that schedule and posts the results in the channel.

Types of routines:

  • Weekly or daily reports: A status digest, a summary of decisions made, a list of what's blocked or waiting.
  • Continuous monitoring: Watch a channel or repository for specific changes. When Claude finds something, it posts an alert or summary here.
  • Regular checks: Review what's pending, flag anything overdue or at risk, surface patterns that matter.

Instead of needing to tag Claude for the same task every week, you set it up once and it runs without you. Claude can keep watch in the channels and tools no one on the team has time to check.

How to set one up

Write one message that says what Claude should read, what to look for, what to post, and when. A routine runs with the tools connected to the channel, so it can compare sources and post only what needs someone's attention:

@Claude every weekday at 9am, compare the onboarding tracker with what was said in this channel yesterday, and post only what needs attention: anything overdue, and anything the thread says has slipped that the tracker still shows on time. Name the owner, link the message, and suggest a next step. If nothing needs attention, post nothing.

On a quiet day this routine posts nothing, so a post from it always means there is something to look at.

When the first result arrives, reply in that thread with what you want different. Claude reads your feedback, learns from it, and applies it to every run that follows. Treat that first post as a draft: a little shaping early keeps the routine useful and worth reading rather than one more message the channel scrolls past.

Check or change what is scheduled

Routines belong to the channel. Each one posts there for everyone to see, and anyone in the channel can list or change them:

  • List: ask @Claude what routines do you have set up in this channel? or send @Claude !scheduled.
  • Change or pause: describe the change, such as "pause the Monday digest until I say I'm back."
  • Stop: name the routine, such as "stop the Friday status."

A routine keeps running even if the person who set it up leaves the channel or the organization, and anyone still in the channel can pause or stop it.

Practice

Loading

Try it

Put one small task on a schedule

In your workspace · 5 minutes

  1. Pick something small you ask for every week.
  2. Send it in one message: what to read, what to post, when (day and time), the format, and what to do when there is nothing to report.
  3. Ask @Claude what routines do you have set up in this channel? to confirm.
  4. When the first post lands, reply in its thread with one change.

Done when: the routine list shows what you meant, and the first post's thread has your change.

Before you move on

Key takeaway: work that recurs can run without anyone asking.

After practicing: You will have one routine listed in a channel, with its first post adjusted from the thread.