What Claude Tag is and how it works
Claude Tag is Claude added to your team's Slack workspace as a member. Once you, a teammate, or an admin adds it to a channel, tag Claude in that channel and Claude replies in that thread. Claude has read the channel before it answers, it can use the tools connected to the channel, and everyone in the channel can see and join the exchange.
Beyond answering one request, Claude can run routines on a schedule (lesson 8(opens in new tab)), act on a standing responsibility when something happens in the channel, and answer the kinds of untagged messages you name (lesson 7(opens in new tab)).
What is different from Claude in a chat
Because Claude is a member of the channel, a few things are different from a chat with Claude on your own:
What it looks like
Reply in the thread(opens in new tab) to add context or change course; Claude reads every reply there, with no new tag. Configure(opens in new tab), under each of Claude's replies, opens the channel's settings.
What Claude can do, with and without tools
Claude does more than reply in the thread. It can take action directly in your team's tools(opens in new tab) and in your own(opens in new tab) (lessons 2(opens in new tab) and 3(opens in new tab)). And even with no tools connected, Claude can already do useful work wherever it has been added:
Where you can work with Claude
You can work with Claude across your workspace:
- A DM: between you and Claude (lesson 2(opens in new tab)).
- A public channel: open to anyone on the team (lesson 3(opens in new tab)).
- A private channel: for a specific group (lesson 4(opens in new tab)).
Claude itself is the same in all three. What changes between them is who can join the work, what Claude can reach, and where it keeps what it learns. The next three lessons go over each, and lesson 5(opens in new tab) helps you choose between them.
Try it
Add Claude to one channel and check that it replies
In your workspace · 5 minutes
- In a channel you already work in, type
/invite @Claudein the message box. - Tag Claude with any short question about the channel's recent work.
- If no reply comes, ask whoever manages Claude Tag for the channel to turn Claude on for it, then try again.
Done when: Claude has replied in the channel, and its answer draws on something already posted there.