Loading

Write a request Claude can work with

Lesson 915 min
In this lessonBy the end, you’ll be able to
  • Set Claude up for success before you send a request
  • Write a request Claude can succeed with
  • Verify Claude's output and give feedback that improves its future work

You have now seen Claude reply on its own, run work on a schedule, and keep going while you are away, which means you can hand it larger jobs than a single question. That kind of work benefits from a different kind of instruction than a one-off ask.

When you hand Claude a task or a responsibility rather than a question, think about what Claude would need to understand the work well enough to know when to step in, when it is done, and how to decide something when you are not around. This lesson walks through choosing the work, writing that request, and what to expect while Claude carries it out.

Step 1: Pick the work

Before you write, think through what you want, what Claude can access, and how you'll know if it worked.

  • Shift from step-by-step thinking to outcome thinking: Picture delegating to someone who understands your workspace completely. What would you ask them to pull together or figure out?
  • Consider the inputs your task needs and make sure Claude can reach them: Does it have access to the tools, files, and threads the work depends on? If unsure, ask @Claude what can you access from this channel? If Claude doesn't have what it needs, either move the task to a channel that does or ask your admin to connect the tool (lesson 5).
  • Think about who can see the work: Check if the channel is appropriate. Sensitive work belongs in a private channel (lesson 4).

Step 2: Write the request

  • State the goal, then the process that matters: Say what you're trying to accomplish and why, and what a good result looks like and where it will go. Add the steps or constraints you care about; for the rest, knowing the intent lets Claude make good calls on the details you didn't spell out.
  • Point to the inputs you want Claude to use in the task: It can read the channel, search the workspace, and use that channel's connections or attached files. If you have an example of a good result, link or paste it, or tell Claude where to find it.
  • Build in a way to check Claude's work: Once you've thought about what success looks like, how will you be able to tell if Claude got it right? Think about ways you can ask Claude to verify the work, like giving it a rubric for what a good result looks like, linking its sources, or separating what it verified from what it inferred.
  • Tell Claude what to prioritize: State what you care about in a good response. Consider things like the audience, the level of polish, what to avoid, or which decisions to bring back to you. When Claude faces a choice you didn't expect, these help steer its judgment.

For some tasks, you may want to write the request differently:

  • For big, complex tasks that need planning, ask Claude to propose an outline of its plan so you can align on an approach before it starts.
  • When the work is exploratory or ambiguous, say so. Give Claude the question and why it matters, then leave room for it to propose a few directions before deciding how to execute.
  • For proactive or scheduled work, tell Claude what it owns and where you decide. One way to do this is to set a north star: a person posts one ambitious, measurable goal in a channel Claude reads and pins it there. Claude in that channel can then propose work toward the goal on its own.

To learn how to set up and run a human-agent team, see the Building Effective Human-Agent Teams course. For examples, see use cases of what Claude can do.

Loading

Step 3: Let Claude work

Claude reacts to your message and posts a short note that it's started. It keeps working without you, and if you're working in a channel, anyone in it can jump in to add context or adjust Claude's plan. Everything stays in the thread, so anyone can pick up where you left off.

You'll see:

  • A progress checklist, edited in place: A longer task gets one message that Claude updates as it works. Those edits send no notification, so look for items ticked off since you last checked, or say in your request that you want a message at the bigger decision points and Claude will post one in the thread.
  • A new reply when Claude needs you or has a result: A question, a problem it cannot solve alone, or the finished work. Claude waits for your answer to a question.
  • Quiet usually means working: If the work gets blocked, Claude usually says so in a reply rather than going silent.

Editing a message you already sent has no effect; send a new reply instead. Each top-level message starts a new task for Claude. Keep separate tasks in different threads, but remember that Claude's channel notes apply to every thread in the channel.

Loading

Step 4: Review the result

Review Claude's work before you use it, and look more closely when more is at stake. A result in a thread arrives without the dashboards or documents you would usually check it against. Because you built verification into the request, you can follow the links, files, or queries it cited to see how it reached its answer.

If a result needs adjusting, see what Claude actually did by reading its checklist. If you spot something that needs fixing:

  • If Claude looked in the wrong place or couldn't reach the right one, move the task to a channel with that tool or ask your admin to connect it.
  • If Claude's work is incomplete, ask which sources or channels it searched. It may have been blocked from some of the sources you would have wanted it to use, or stopped the task early.
  • If your request wasn't clear, reply and rewrite it. Include what you want, the form, what to prioritize, and where to look.
  • If Claude missed a pattern your team follows, including how you check work, save it to memory so everyone in the channel benefits going forward (lesson 6).

Try it

Run one real task through all four steps

In your workspace · 15 minutes

  1. Pick a task and confirm Claude can reach what it needs: @Claude what can you access from this channel?
  2. Write the request with the goal, where to look, a way to check, and what to prioritize, then send it in the channel where the material is.
  3. While it runs, reply in the thread to add one thing.
  4. Review the result against its links, then save one correction with remember for this channel.

Done when: you have checked the result, and the channel's notes hold your correction.

Before you move on

Key takeaway: hand over a whole task with a goal, its inputs, and a way to check it; steer in the thread; check the result before you use it.

After practicing: You will have run one real task from request to reviewed result, and saved the correction it needed for next time.